# Linear × Claude Managed Agents bridge

Stateless webhook bridge: Linear `AgentSessionEvent` → Managed Agents session (with routing metadata) → `session.status_idled` webhook → `createAgentActivity` reply.

## When the user asks to set this up, get it working, or debug it

1. **Invoke `/claude-api` first.** That skill loads the full Managed Agents API reference (agents, sessions, environments, events, webhooks, outcomes, multiagent, vaults, memory stores). Use it as the source of truth for any SDK call you write or edit. Don't guess field names.
2. **Read `./skill.md`** and walk the user through it step by step. It has the ordered checklist, every gotcha (workspace-scoped webhooks, `actor=app` OAuth, the 10-second ack rule, retrieve-then-filter, the open install endpoint), and the debugging table.
3. **After the base bridge works, offer extensions.** Ask the user which (if any) they want, then edit `agents/linear-assistant.md` and run a bare `ant apply --yes`, which publishes the edit as a new agent version, and/or edit `src/agent.ts` for the session side. A new resource is one more file (`memory_stores/<name>.yaml`, `vaults/<name>.yaml`, another `agents/<name>.md`) that `ant apply --yes agents environments memory_stores vaults` (name whichever directories exist) creates and records in `claude-lock.json`; read its ID in `src/resources.ts` the way the agent's is read.
   - **GitHub repo**: mount a repo into the session container (`resources: [{type: "github_repository", ...}]` on `sessions.create`)
   - **MCP tools**: e.g. Linear or GitHub MCP so the agent can act, not only reply (`mcp_servers` + `mcp_toolset` in `agents/linear-assistant.md`, a `vaults/<name>.yaml` for the credential, which `ant apply` manages from ant 1.34, then `vault_ids` on the session)
   - **Outcomes**: rubric-graded iterate loop (`user.define_outcome` event instead of `user.message`)
   - **Multiagent**: coordinator + subagent roster (`multiagent: {type: coordinator, agents: [./<other>.md]}` in `agents/linear-assistant.md`; `ant apply` resolves the path and pins the version)
   - **Memory store**: cross-session persistence (add `memory_stores/<name>.yaml`, apply it, then `resources: [{type: "memory_store", ...}]` on `sessions.create` with the store's ID from `claude-lock.json`)
   - **Custom tools**: host-side execution via `agent.custom_tool_use` / `user.custom_tool_result`

   Pull exact shapes from the `/claude-api` skill's `shared/managed-agents-*.md` docs.

Run the server with `bun run dev`. Agent provisioning is `ant apply --yes agents environments` from this directory (ant 2.0 or later; name the directories rather than `.`, and pass `--yes` because you have no terminal for its confirmation prompt, or `--dry-run` to show the plan first): it creates the agent and environment from `agents/linear-assistant.md` and `environments/linear-assistant.yaml`, records their IDs in `claude-lock.json`, which `src/resources.ts` reads, and on re-runs pushes file edits onto the same resources. It needs `ant auth login` or an exported `ANTHROPIC_API_KEY`; it does not read `.env`. If it prints `refusing to apply`, a resource was changed or archived in the Console: show the user the reason before reaching for `--force`.
