# Linear × Claude Managed Agents

`@mention` a Claude [Managed Agent](https://platform.claude.com/docs/en/managed-agents/overview) in a Linear issue, or assign the issue to it, and get the reply as a comment. The bridge is stateless: the session's `metadata` (`linear_session_id`, `linear_org_id`) is the only routing state, so there is no database and no mapping table.

```
Linear @mention ──▶ /linear-webhook ──▶ sessions.create (+ metadata) ──▶ 200
                                                   │
                                 Claude runs to idle on Anthropic infra
                                                   │
/managed-agents/webhook ◀── session.status_idled ◀─┘
      │
      └──▶ sessions.retrieve → read metadata → createAgentActivity
```

## Quickstart

Needs [Bun](https://bun.sh/), the [`ant` CLI](https://platform.claude.com/docs/en/cli-sdks-libraries/cli/quickstart) 2.0 or later (`brew install anthropics/tap/ant`), a public HTTPS tunnel such as ngrok, admin rights on a Linear workspace, and Anthropic auth: `ant auth login` once, or an API key from [platform.claude.com](https://platform.claude.com/).

```bash
cd managed-agents/linear
bun install
claude "walk me through setting this up"   # reads skill.md and drives the rest
```

Claude walks through the Linear OAuth app, the agent and webhook, the env vars, and `bun run dev` in the order that works.

Or by hand:

```bash
ant auth login                  # or export ANTHROPIC_API_KEY
ant apply agents environments   # creates the agent + environment, records their IDs in claude-lock.json
cp .env.example .env            # then follow the local dev checklist in skill.md for the Linear and webhook halves
bun run dev
```

[`ant apply`](https://platform.claude.com/docs/en/cli-sdks-libraries/cli/apply) reads the agent from [`agents/linear-assistant.md`](agents/linear-assistant.md), whose frontmatter is the configuration and whose prose is the system prompt, and the environment from [`environments/linear-assistant.yaml`](environments/linear-assistant.yaml). It shows the plan and creates both once you approve, and the bridge reads their IDs from the `claude-lock.json` it writes. To change the agent (model, prompt, tools), edit its file and run a bare `ant apply`, which reconciles every file the lockfile tracks and publishes a new version of the same agent. This repository ignores `claude-lock.json`, since every reader creates their own resources. In a project of your own, commit it.

## Before you expose it

`/oauth/authorize` has no login in front of it, and every mention from an installed workspace runs a session on your Anthropic credentials. So the first Linear workspace to install owns the bridge, and installs from any other workspace are refused and revoked. To pin that choice, or to serve more than one workspace, set `LINEAR_ALLOWED_ORG_IDS` in `.env` (the server logs the organization ID on install). See `skill.md`, "Issue text is untrusted input", for what a mention can make the agent do.

## Files

| | |
|---|---|
| `agents/linear-assistant.md`, `environments/linear-assistant.yaml` | The agent and its environment, as files for `ant apply` |
| `src/resources.ts` | Reads the agent and environment IDs from `claude-lock.json`, falling back to `CLAUDE_*_ID` where it has no entry |
| `src/main.ts` | Bun server, routes |
| `src/oauth.ts` | Linear OAuth (`actor=app`, single-use `state`) + token store |
| `src/agent.ts` | `sessions.create` + `user.message` with routing metadata |
| `src/managed-agents-webhook.ts` | `beta.webhooks.unwrap` → filter by metadata → post reply |
| `skill.md` | Mental model, gotchas, setup checklist, debugging |

Requires `@anthropic-ai/sdk` ≥ 1.0.0.
