# Setup tips & tricks: Linear × Claude Managed Agents webhook bridge

Things that aren't obvious from the docs and tend to cost debugging time.

---

## Mental model

### A webhook is "call me when something happens"

It's an HTTP POST a service sends to a URL you gave it, with a small JSON body describing an event. You register the URL once, and the service calls it whenever the event fires. No polling, no held-open connections.

### The bridge is mandatory (today)

Linear's Agent Platform and Managed Agents don't share a wire format or credentials. Something has to translate "Linear @mention" → "`user.message`" on the way in, and "session idle" → "Linear comment" on the way out, while holding both sets of keys. That's the bridge.

### Two webhooks, one bridge

- **Linear → bridge** (`/linear-webhook`) fires on @mention or assignment. Payload carries `agentSession.id`, `organizationId`, and issue context.
- **Anthropic → bridge** (`/managed-agents/webhook`) fires on session idle. Payload carries **only** the session ID.

Neither carries a "callback URL." Neither carries the agent's output. Both are *signals* with IDs.

### The webhook is a doorbell, not a delivery

Anthropic's `session.status_idled` payload is deliberately thin: `{type, id}`. You always follow up with `sessions.retrieve(id)` (to get metadata) and `sessions.events.list(id)` (to get the output). Push the signal, pull the data. Retries stay cheap and data is never stale.

### `metadata` is the entire routing state

When the bridge creates the session it sets `metadata: {linear_session_id, linear_org_id}`. When the idle webhook arrives later with only a session ID, the bridge retrieves the session, reads those keys back, and knows exactly where to reply, with nothing stored in the bridge itself. This is what makes it stateless.

---

## Gotchas

### Anthropic webhooks are workspace-scoped

The endpoint you register in Console only receives events for sessions **in that same workspace**. If your Anthropic credentials belong to workspace A but you registered the endpoint in workspace B, you get **zero deliveries, silently**. Match the workspace picker on the Console's Webhooks page to the Workspace column on your API key, or to the workspace `ant auth login` signed you into.

### A workspace webhook fires for *every* session in the workspace

Not only yours. If the Anthropic workspace is shared with other agents, scripts, or teammates, every `session.status_idled` in that workspace hits your endpoint. Your handler **must** filter: `sessions.retrieve(id)` → check for your `metadata` keys → return 204 for anything that isn't yours. Also catch 404/403 on `sessions.retrieve`, and only those. Sessions created under other API keys in the same workspace aren't readable by yours, but a 429 or 5xx is a real failure that should be retried.

Corollaries: subscribe only to the event types you need (`session.status_idled`, `session.status_terminated`), not "All events". For production, consider a dedicated Anthropic workspace so there are no unrelated sessions to discard.

### Linear OAuth apps are workspace-admin-only

OAuth apps live at `linear.app/<your-workspace>/settings/api`. In the sidebar it's **Administration → API**, then the **OAuth Applications** section. If you're not an admin of your company workspace, spin up a free personal workspace for testing. It takes two minutes and you won't install an experimental agent into production.

When creating the app, the **Developer URL** field is required but cosmetic (it's a link shown on the consent screen). Any real `https://` URL is fine.

### `actor=app` is the load-bearing OAuth parameter

`scope=app:assignable,app:mentionable` + `actor=app` is what creates an **app user** in the Linear workspace that shows up in the @-picker. A personal `LINEAR_API_KEY` won't do this. The bridge must post back *as the app*, via the OAuth token.

### `BASE_URL` has to match the callback URL exactly

`src/oauth.ts` builds the redirect URI as `${BASE_URL}/oauth/callback` and sends it on both the authorize redirect and the token exchange. Linear rejects the exchange unless it matches the callback URL registered on the OAuth app character for character. A new ngrok URL means updating both `.env` and the Linear app.

### The first install owns the bridge

`/oauth/authorize` has no login in front of it. Anyone who can reach the server could install the agent into a Linear workspace they administer, and from then on every mention there would run a session on your Anthropic credentials. So the gate fails closed. With `LINEAR_ALLOWED_ORG_IDS` unset, the first workspace to install is the only one the bridge serves: a later install from a different workspace gets a 403 and its token is revoked, and webhook events from it are ignored. Install your own workspace right after you start the server, and check the log line names it.

Set `LINEAR_ALLOWED_ORG_IDS` to a comma-separated list of organization IDs to pin that choice or to serve more than one workspace. The server logs the organization ID on each install. To hand the bridge to a different workspace, delete `.linear-tokens.json` and install again.

The flow also uses a single-use `state` value that expires after 10 minutes, so a callback only succeeds if this server started it. Restarting the server forgets pending states. If you see "Unknown or expired state", start again at `/oauth/authorize`.

### The idle webhook only trusts routes it signed

`metadata` says where to reply, but it does not prove the session is the bridge's. Anyone with credentials for the same Anthropic workspace can start a session, on this same agent, with `linear_session_id` and `linear_org_id` of their choosing. A handler that trusted those keys would post their text into your Linear issue with your token. Checking `session.agent.id` and `session.environment_id` is a useful first filter and nothing more, because agent IDs are not secrets.

So at kickoff `src/agent.ts` stores `linear_route_sig`, an HMAC over the Claude session ID, the Linear session ID, and the organization ID, keyed by a secret derived from `LINEAR_CLIENT_SECRET`, which never leaves the bridge. `src/managed-agents-webhook.ts` recomputes it and compares in constant time before posting anything. The Claude session ID is part of the signed text on purpose: metadata is readable by the same people who can forge it, so a signature over the route alone could be copied onto another session. The signature is also single-use. A signed session is still a session that anyone with workspace credentials can send another message to, and its next idle would post their text into the issue. So once the bridge has delivered, or decided it never will, it deletes `linear_route_sig` from the metadata, and later idles are refused. A retryable failure leaves it in place so the retry can still verify. The bridge also remembers delivered sessions in memory and takes a per-session lock right after verifying, because the remote delete can fail and two idle events for one session carry different event ids. And the signed text includes an issued-at time: a route older than 24 hours is refused, so one whose delivery keeps failing does not stay live with no end. An agent run longer than that loses its reply. Raise `MAX_AGE_SECONDS` in `src/route-signature.ts` if yours do. If you fork this, keep the verify call between the metadata read and the first Linear call, and keep the delete after the delivery. Rotating `LINEAR_CLIENT_SECRET` invalidates the signatures of sessions still running, and their replies are dropped with a log line.

### Issue text is untrusted input

The prompt is the issue title, description, and comments, which anyone with access to the Linear workspace can write. `src/agent.ts` wraps each piece in a tag such as `<linear_issue_description>` and the system prompt tells the agent to treat tagged text as data. That lowers the odds that an injected instruction is followed. It does not remove them. The agent has the full toolset (`bash`, web fetch) with `always_allow`, in a sandbox with unrestricted egress, and nobody approves a step. Treat it like running a script a stranger wrote: keep secrets out of the sandbox, and if you mount a repo or add MCP tools, scope their credentials to what a hostile issue should be able to touch. `environments/linear-assistant.yaml` is where to switch networking to `limited` with an allowlist.

### Linear's 10-second ack rule

The bridge must post *some* `agentActivity` (a `{type: "thought"}` is enough) within 10 seconds of receiving the `AgentSessionEvent`, or Linear marks the session failed. Do this *before* creating the Managed Agents session.

### `event.id` is your idempotency key

Anthropic retries failed deliveries with the **same** top-level `event.id`. Dedupe on it, but only mark an id handled once handling finished. If it threw, the retry has to be processed or the reply is lost. A duplicate that arrives while the first attempt is still running gets a 503, not a 204: acking it would mark the event delivered while the outcome is still unknown. Return 2xx once you've either handled it or decided to ignore it. Anything else triggers a retry, and ~20 consecutive failures auto-disables your endpoint. That is why a Linear error a retry can't fix (no token for the org, a revoked install or a refused token refresh, an agent session Linear has closed) is logged and acked instead of thrown.

### Stop interrupts the run, best effort

Linear sends Stop as a `prompted` event whose activity carries `signal: "stop"`. Treated as a prompt, it would start a second session. `src/agent.ts` remembers which Claude session is working on each Linear session, sends that session `user.interrupt`, posts "Stopped.", and the idle webhook then skips the interrupted run's half-finished text.

That map is the one piece of state the bridge keeps, and it lives in memory. After a restart the bridge has no record of runs started before it, so Stop says exactly that instead of claiming a stop that did not happen. Reply routing never depends on the map. It still reads `metadata`. For production, keep `linear_session_id → session.id` in Redis or a DB.

### No approval surface, so tools are `always_allow`

`agents/linear-assistant.md` sets `permission_policy: {type: always_allow}` on the toolset. An `always_ask` tool idles the session to wait for a confirmation, the idle webhook fires, and the bridge posts whatever partial text exists. If you add an approval flow (Linear's `elicitation` activity plus `user.tool_confirmation`), switch the risky tools back to `always_ask`.

### Signature header names

The docs say `X-Webhook-Signature`. The wire uses `Webhook-Signature` / `Webhook-Id` / `Webhook-Timestamp` (Standard Webhooks spec). The SDK's `webhooks.unwrap()` handles this, so it only matters if you're verifying by hand.

---

## Local dev checklist

1. `ngrok http 3000` (or `cloudflared tunnel`) → note the public URL and set it as `BASE_URL` in `.env` (`cp .env.example .env` first). Everything below uses it.
2. `ant auth login` (or export `ANTHROPIC_API_KEY`), then `ant apply agents environments`. It creates the agent and environment and writes their IDs to `claude-lock.json`, which the bridge reads at startup. Nothing to paste into `.env` for them.
3. Linear OAuth app (**Administration → API → OAuth Applications → Create new**): Developer URL = any real `https://` URL (cosmetic). Callback `<url>/oauth/callback`. Webhook `<url>/linear-webhook`, events = Agent session events → copy client ID/secret + webhook secret into `.env`.
4. Claude Console → **Manage → Webhooks**: `<url>/managed-agents/webhook`, events = `session.status_idled` + `session.status_terminated` → copy `whsec_…` → `ANTHROPIC_WEBHOOK_SIGNING_KEY`. **Same workspace as your Anthropic credentials.**
5. `bun run dev`.
6. Visit `<url>/oauth/authorize` → approve → "Agent installed." The server logs `[oauth] installed in "<name>" (<org-id>)`. That workspace now owns the bridge. Put the ID in `LINEAR_ALLOWED_ORG_IDS` to pin it.
7. @mention it in an issue.

### Debugging a silent failure

- **"Thinking…" never appears** → Linear webhook isn't reaching you. Check the Linear app's webhook URL and that ngrok is up. If the log shows `ignored event from org …`, a different workspace installed first or that workspace isn't in `LINEAR_ALLOWED_ORG_IDS`.
- **"Thinking…" appears but no reply** → check `curl localhost:4040/api/requests/http` (ngrok's request log). If no POST to `/managed-agents/webhook`: workspace mismatch on the Anthropic side, or endpoint not saved. If POST arrives with 401: signing key mismatch. If the log shows `could not post to linear=…`: the message names the cause, usually a missing `.linear-tokens.json` entry (reinstall at `/oauth/authorize`).
- **`FATAL: … .linear-tokens.json is not valid`** at startup → the token file is corrupt. The bridge refuses to start on it, because reading it as empty would let any workspace install. Fix the JSON, or delete the file and reinstall at `/oauth/authorize`.
- **`FATAL: no agent or environment ID`** → `ant apply agents environments` hasn't run in this directory yet, so there is no `claude-lock.json` beside `package.json`, or it stopped partway and the lockfile lacks one of the two (run it again and read its error). If you ran it from another directory, the lockfile is there instead: run it again from here.
- **`ant apply` fails with 409 on the environment** → environment names are unique per workspace and someone already created `quickstart-linear-assistant-env` there (an earlier run of this quickstart's old `agents/setup.sh`, usually). The environment is created first, so the agent was not created either. `ant apply` can't adopt an existing resource: change `name` in `environments/linear-assistant.yaml` and run `ant apply agents environments` again. To reuse the existing environment instead, delete `environments/linear-assistant.yaml`, set its ID as `CLAUDE_ENVIRONMENT_ID` in `.env`, and run `ant apply agents`.
- **The agent answers with an old prompt or model** → check the `Using agent ... (from ...)` line the bridge prints at startup. `from CLAUDE_AGENT_ID` means there is no `claude-lock.json` entry and an ID from `.env` is in use (an older setup of this bridge wrote IDs there): run `ant apply agents environments` here, or delete the stale lines.
- **`Linear refused to refresh the token for org …`** in the log → Linear answered `invalid_grant`: the workspace uninstalled the app. Reinstall at `/oauth/authorize`. An `invalid_client` in the log instead means `LINEAR_CLIENT_SECRET` is wrong.
- **"Linear rejected the install"** after approving → the server log has Linear's response. The usual cause is `BASE_URL` not matching the app's callback URL.
- **The bot answers with an old prompt or model** → Bun loads `.env.local` over `.env`. If you have one left from the cookbook version of this bridge, delete it.

---

## Production notes

- Replace ngrok with a real deploy (Cloudflare Workers, Fly, etc.). Nothing else changes.
- Replace the in-memory `seenEventIds` Set and the pending OAuth `state` map with Redis or a DB for multi-instance deploys.
- Replace the `.linear-tokens.json` file with a real secret store. The bridge writes it owner-only (`0600`) and replaces it atomically, which is enough for a laptop and not for a server.
- Narrow the Anthropic endpoint's event subscription to exactly what you handle.
